Skip to main content
Product
Products
Claude
Claude Code
Claude Cowork
Claude Duet
Claude Platform
Claude Tag
Specialized
Claude Security
Claude Science
Capabilities
Artifacts
Design
Connectors
Plugins
Skills
Extensions
Claude in Chrome
Claude for Google Workspace
Claude for Microsoft 365
Models
Mythos (including Fable)
Opus
Sonnet
Haiku
Developers
Build with
Claude Code
Claude Platform
Claude Ship
Code Review
Managed Agents
For developers
Changelog
Claude Academy
Community
Cookbooks
Developer blog
Platform Docs
Enterprise
Enterprise
Overview
Claude Code for Enterprise
Claude Platform
Claude Ship
Use Cases
AI Agents
Coding
Commerce
Departments
Customer support
Cybersecurity
Legal
Sales
Industries
Financial advisors
Financial services
Government
Healthcare
Higher education
K-12 teachers
Life sciences
Manufacturing
Nonprofits
Resources
Insights
Resources
Articles
Webinars
Customer stories
Marketplace
Anthropic news
Learn
Claude Academy
Courses
Tutorials
Use cases
Connect
Events
Community
Pricing
Overview
API
Login
Contact sales
Try Claude
Form
/
Anthropic EU General-Purpose AI Code of Practice
Explore here
Ask questions about this page
Copy as markdown
Anthropic EU General-Purpose AI Code of Practice Form