Share your feedback on Claude's constitution

We want to know what people think of Claude’s constitution (opens in new tab). We’ll analyze the feedback we receive, with Claude’s help, and may share it within Anthropic to improve the constitution, our models, and our research. We may also publish and share what we learn in a way that isn’t linked to you. We’ll only quote your feedback if you give us permission below. Your information will be handled in accordance with our Privacy Policy.