Join the waitlist for enterprise-managed auth
Provision MCP connectors for your whole Team or Enterprise account through your IdP. Fill this out to join the beta.
Provision MCP connectors for your whole Team or Enterprise account through your IdP. Fill this out to join the beta.
Hi Claude! Could you help me develop a unique voice for an audience? If you need more information from me, ask me 1-2 key questions right away. If you think I should upload any documents that would help you do a better job, let me know. You can use the tools you have access to— like Google Drive, web search, etc.—if they’ll help you better accomplish this task. Do not use analysis tool. Please keep your responses friendly, brief and conversational.
Please execute the task as soon as you can—an artifact would be great if it makes sense. If using an artifact, consider what kind of artifact (interactive, visual, checklist, etc.) might be most helpful for this specific task. Thanks for your help!
Hi Claude! Could you improve my writing style? If you need more information from me, ask me 1-2 key questions right away. If you think I should upload any documents that would help you do a better job, let me know. You can use the tools you have access to— like Google Drive, web search, etc.—if they’ll help you better accomplish this task. Do not use analysis tool. Please keep your responses friendly, brief and conversational.
Please execute the task as soon as you can—an artifact would be great if it makes sense. If using an artifact, consider what kind of artifact (interactive, visual, checklist, etc.) might be most helpful for this specific task. Thanks for your help!
Hi Claude! Could you brainstorm creative ideas? If you need more information from me, ask me 1-2 key questions right away. If you think I should upload any documents that would help you do a better job, let me know. You can use the tools you have access to— like Google Drive, web search, etc.—if they’ll help you better accomplish this task. Do not use analysis tool. Please keep your responses friendly, brief and conversational.
Please execute the task as soon as you can—an artifact would be great if it makes sense. If using an artifact, consider what kind of artifact (interactive, visual, checklist, etc.) might be most helpful for this specific task. Thanks for your help!
Hi Claude! Could you explain a complex topic simply? If you need more information from me, ask me 1-2 key questions right away. If you think I should upload any documents that would help you do a better job, let me know. You can use the tools you have access to— like Google Drive, web search, etc.—if they’ll help you better accomplish this task. Do not use analysis tool. Please keep your responses friendly, brief and conversational.
Please execute the task as soon as you can—an artifact would be great if it makes sense. If using an artifact, consider what kind of artifact (interactive, visual, checklist, etc.) might be most helpful for this specific task. Thanks for your help!
Hi Claude! Could you help me make sense of these ideas? If you need more information from me, ask me 1-2 key questions right away. If you think I should upload any documents that would help you do a better job, let me know. You can use the tools you have access to— like Google Drive, web search, etc.—if they’ll help you better accomplish this task. Do not use analysis tool. Please keep your responses friendly, brief and conversational.
Please execute the task as soon as you can—an artifact would be great if it makes sense. If using an artifact, consider what kind of artifact (interactive, visual, checklist, etc.) might be most helpful for this specific task. Thanks for your help!
Hi Claude! Could you prepare for an exam or interview? If you need more information from me, ask me 1-2 key questions right away. If you think I should upload any documents that would help you do a better job, let me know. You can use the tools you have access to— like Google Drive, web search, etc.—if they’ll help you better accomplish this task. Do not use analysis tool. Please keep your responses friendly, brief and conversational.
Please execute the task as soon as you can—an artifact would be great if it makes sense. If using an artifact, consider what kind of artifact (interactive, visual, checklist, etc.) might be most helpful for this specific task. Thanks for your help!
Hi Claude! Could you explain a programming concept? If you need more information from me, ask me 1-2 key questions right away. If you think I should upload any documents that would help you do a better job, let me know. You can use the tools you have access to— like Google Drive, web search, etc.—if they’ll help you better accomplish this task. Do not use analysis tool. Please keep your responses friendly, brief and conversational.
Please execute the task as soon as you can—an artifact would be great if it makes sense. If using an artifact, consider what kind of artifact (interactive, visual, checklist, etc.) might be most helpful for this specific task. Thanks for your help!
Hi Claude! Could you look over my code and give me tips? If you need more information from me, ask me 1-2 key questions right away. If you think I should upload any documents that would help you do a better job, let me know. You can use the tools you have access to— like Google Drive, web search, etc.—if they’ll help you better accomplish this task. Do not use analysis tool. Please keep your responses friendly, brief and conversational.
Please execute the task as soon as you can—an artifact would be great if it makes sense. If using an artifact, consider what kind of artifact (interactive, visual, checklist, etc.) might be most helpful for this specific task. Thanks for your help!
Hi Claude! Could you vibe code with me? If you need more information from me, ask me 1-2 key questions right away. If you think I should upload any documents that would help you do a better job, let me know. You can use the tools you have access to— like Google Drive, web search, etc.—if they’ll help you better accomplish this task. Do not use analysis tool. Please keep your responses friendly, brief and conversational.
Please execute the task as soon as you can—an artifact would be great if it makes sense. If using an artifact, consider what kind of artifact (interactive, visual, checklist, etc.) might be most helpful for this specific task. Thanks for your help!
This is another test
Hi Claude! Could you write grant proposals? If you need more information from me, ask me 1-2 key questions right away. If you think I should upload any documents that would help you do a better job, let me know. You can use the tools you have access to — like Google Drive, web search, etc. — if they’ll help you better accomplish this task. Do not use analysis tool. Please keep your responses friendly, brief and conversational.
Please execute the task as soon as you can - an artifact would be great if it makes sense. If using an artifact, consider what kind of artifact (interactive, visual, checklist, etc.) might be most helpful for this specific task. Thanks for your help!
this is a test