Enterprise Frontier Safeguards
Companies can now apply using the form in the Verification Portal. Individuals can register their interest below.
Enterprise Frontier Safeguards (EFS) is rolling out to eligible customers in phases.
EFS combines zero data retention (ZDR) with state-of-the-art safeguards for detecting misuse. EFS works by storing data in cloud infrastructure controlled by the customer, not Anthropic.
Completing this form does not guarantee your organization access to the controls. For more information please reach out to your account team.